# claude-docs

Connects Claude to [Claude Docs](https://support.claude.com/en/articles/16923645-get-started-with-claude-docs).
A request for a document meant for other people, such as a spec, a proposal, or a write-up of a
plan, then goes to Claude Docs, and Claude gives you the doc's link when it's drafted.
